---
name: Bug report
about: Create a report to help us improve
title: ""
labels: bug
assignees: ""
---

**Describe the bug**
A clear and concise description of what the bug is.

**To Reproduce**
Steps to reproduce the behavior:

1. Go to '...'
2. Click on '....'
3. Scroll down to '....'
4. See error

**Expected behavior**
A clear and concise description of what you expected to happen.

**Screenshots**
If applicable, add screenshots to help explain your problem.

**Workflow yml file**
If it's not sensitive, consider including a paste of your full Claude workflow.yml file.

**API Provider**

[ ] Anthropic First-Party API (default)
[ ] AWS Bedrock
[ ] GCP Vertex

**Additional context**
Add any other context about the problem here.
